# Nautical greetings

- Ahoy!
- Ahoy, matey!
- Land ho!
- All hands on deck!
